---
title: Claude Haiku 5.5
url: https://platform.claude.com/docs/en/models/haiku-5-5/overview
description: "An overview of Claude Haiku 5.5: what it's for, model IDs on every platform, context window, output limits, pricing, availability, and the guides and resources for building with it."
---

**Latest.** Released October 7, 2026.

For high-volume, latency-sensitive tasks such as classification, extraction, and routing

Model ID: `claude-haiku-5-5`

Context window: 1M tokens · Max output: 128K tokens · Input pricing: From $0.10 / MTok · Output pricing: From $0.50 / MTok

[Announcement](https://www.anthropic.com/claude-haiku-5-5) · [What’s new](https://platform.claude.com/docs/en/models/haiku-5-5/whats-new-haiku-5-5) · [Migration guide](https://platform.claude.com/docs/en/models/haiku-5-5/migration-guide)

## Overview

Claude Haiku 5.5 is built for high-volume, latency-sensitive work such as classification, routing, extraction, and subagent tasks. It supports adaptive thinking with the effort parameter, a 1M token context window, and up to 128k output tokens. It uses the same newer tokenizer as Claude 4.7 and later models, so the same text counts as approximately 30 percent more tokens than on Claude Haiku 4.5. Its thinking blocks work only in the account that produced them, or in an account linked to it.

For code changes, see the [migration guide](https://platform.claude.com/docs/en/models/haiku-5-5/migration-guide). For model IDs, pricing, and limits, see the [Claude Haiku 5.5 overview](https://platform.claude.com/docs/en/models/haiku-5-5/overview). For prompting guidance, see [Prompting Claude Haiku 5.5](https://platform.claude.com/docs/en/build-with-claude/prompt-engineering/prompting-claude-haiku-5-5).

[What’s new in Claude Haiku 5.5](https://platform.claude.com/docs/en/models/haiku-5-5/whats-new-haiku-5-5)

## How it compares

| Model | Context | Max output | Price / MTok | Latency | Thinking | Default effort | Knowledge cutoff |
| :---- | :---- | :---- | :---- | :---- | :---- | :---- | :---- |
| [Claude Fable 5.2](https://platform.claude.com/docs/en/models/fable-5-2/overview) | 1M | 128K | $8 / $40 | Moderate | Adaptive (always on) | `high` | Jun 2026 |
| [Claude Opus 5.6](https://platform.claude.com/docs/en/models/opus-5-6/overview) | 1M | 128K | $4 / $20 | Moderate | Adaptive (always on) | `medium` | Oct 2026 |
| [Claude Sonnet 5.6](https://platform.claude.com/docs/en/models/sonnet-5-6/overview) | 1M | 128K | $2 / $10 | Fast | Adaptive (always on) | `medium` | Oct 2026 |
| **Claude Haiku 5.5** (this model) | 1M | 128K | From $0.10 / $0.50 | Fastest | Adaptive | `medium` | Jun 2026 |

* **Context:** 1M tokens is roughly 555k words or 2.5M Unicode characters on the current tokenizer (introduced with Claude Opus 4.7); models before it fit about 750k words in 1M tokens. 200k tokens is roughly 150k words.
* **Max output:** Synchronous Messages API limit. On the Message Batches API, Claude Opus 5.5, Claude Opus 5, Claude Sonnet 5.5, Claude Sonnet 5, Claude Haiku 5.5, Claude Opus 4.8, Claude Opus 4.7, Claude Opus 4.6, and Claude Sonnet 4.6 support up to 300k output tokens with the output-300k-2026-03-24 beta header.
* **Price / MTok:** Input / output, base price per million tokens. Batch API requests are 50% off; prompt caching reads cost 10% of the base input price (2.5% on Claude Fable 5.2, Claude Mythos 5.2, Claude Fable 5.1, and Claude Mythos 5.1, 5% on Claude Opus 5.6, Claude Opus 5.5, Claude Sonnet 5.6, and Claude Sonnet 5.5). See Pricing for the full list.
* **Latency:** Comparative latency, relative to the current lineup, as published in the models overview. Actual latency depends on prompt length, output length, and thinking effort.
* **Thinking:** Adaptive thinking lets the model decide how much to think, steered by effort. Extended thinking is the manual budget\_tokens mode on earlier models.
* **Default effort:** The effort parameter’s default on the Claude API. Models without a value don’t support the parameter.
* **Knowledge cutoff:** Reliable knowledge cutoff: the date through which the model’s knowledge is most extensive and reliable.

## Specifications

### Model IDs

| Platform | Model ID |
| :---- | :---- |
| Claude API | `claude-haiku-5-5` |
| [Amazon Bedrock](https://platform.claude.com/docs/en/build-with-claude/claude-in-amazon-bedrock) | `anthropic.claude-haiku-5-5` |
| [Amazon Bedrock (bedrock-runtime)](https://platform.claude.com/docs/en/build-with-claude/claude-on-amazon-bedrock-legacy) | `global.anthropic.claude-haiku-5-5` |
| [Claude Models on Google Cloud (Google managed)](https://platform.claude.com/docs/en/build-with-claude/claude-models-on-google-cloud/google-managed) | `claude-haiku-5-5` |
| [Microsoft Foundry](https://platform.claude.com/docs/en/build-with-claude/claude-in-microsoft-foundry) | `claude-haiku-5-5` |
| [Claude Platform on AWS](https://platform.claude.com/docs/en/build-with-claude/claude-platform-on-aws) | `claude-haiku-5-5` |
| [Claude Models on Google Cloud (Anthropic managed)](https://platform.claude.com/docs/en/build-with-claude/claude-models-on-google-cloud/anthropic-managed) | `claude-haiku-5-5` |

### Pricing

| Feature | Value |
| :---- | :---- |
| Input | $0.10 / MTok for prompts up to 100,000 tokens; $0.50 / MTok for prompts over 100,000 tokens |
| Output | $0.50 / MTok for prompts up to 100,000 tokens; $2.50 / MTok for prompts over 100,000 tokens |
| [5m cache write](https://platform.claude.com/docs/en/build-with-claude/prompt-caching) | $0.125 / MTok for prompts up to 100,000 tokens; $0.625 / MTok for prompts over 100,000 tokens |
| [1h cache write](https://platform.claude.com/docs/en/build-with-claude/prompt-caching) | $0.20 / MTok for prompts up to 100,000 tokens; $1 / MTok for prompts over 100,000 tokens |
| [Cache read](https://platform.claude.com/docs/en/build-with-claude/prompt-caching) | $0.01 / MTok for prompts up to 100,000 tokens; $0.05 / MTok for prompts over 100,000 tokens |
| [Batch API](https://platform.claude.com/docs/en/build-with-claude/batch-processing) | 50% discount on input and output |

[Full price list](https://platform.claude.com/docs/en/about-claude/pricing)

### Capabilities

| Feature | Value |
| :---- | :---- |
| [Context window](https://platform.claude.com/docs/en/build-with-claude/context-windows) | 1M tokens |
| Max output | 128K tokens |
| [Max output (Batch API, beta)](https://platform.claude.com/docs/en/build-with-claude/batch-processing#extended-output-beta) | 300K tokens |
| [Thinking](https://platform.claude.com/docs/en/build-with-claude/thinking) | Adaptive |
| [Default effort](https://platform.claude.com/docs/en/build-with-claude/effort) | `medium` |
| Comparative latency | Fastest |
| Input → output | Text and images → text |
| Reliable knowledge cutoff | Jun 2026 |
| Training data cutoff | Jun 2026 |

### Availability

| Feature | Value |
| :---- | :---- |
| [Status](https://platform.claude.com/docs/en/about-claude/model-deprecations) | Active (latest) |
| Released | October 7, 2026 |
| Retirement | Not sooner than October 7, 2027 |
| Platforms | Claude API, [Amazon Bedrock](https://platform.claude.com/docs/en/build-with-claude/claude-in-amazon-bedrock), [Amazon Bedrock (bedrock-runtime)](https://platform.claude.com/docs/en/build-with-claude/claude-on-amazon-bedrock-legacy), [Claude Models on Google Cloud (Google managed)](https://platform.claude.com/docs/en/build-with-claude/claude-models-on-google-cloud/google-managed), [Microsoft Foundry](https://platform.claude.com/docs/en/build-with-claude/claude-in-microsoft-foundry), [Claude Platform on AWS](https://platform.claude.com/docs/en/build-with-claude/claude-platform-on-aws), [Claude Models on Google Cloud (Anthropic managed)](https://platform.claude.com/docs/en/build-with-claude/claude-models-on-google-cloud/anthropic-managed) |

## Good to know

* Adaptive thinking is on by default. Control thinking depth with the [effort parameter](https://platform.claude.com/docs/en/build-with-claude/effort).
* Omit `temperature`, `top_p`, and `top_k`.
* On the [Message Batches API](https://platform.claude.com/docs/en/build-with-claude/batch-processing#extended-output-beta), Claude Haiku 5.5 supports up to 300k output tokens with the `output-300k-2026-03-24` beta header.
* The minimum cacheable prompt length is 512 tokens. See [Prompt caching](https://platform.claude.com/docs/en/build-with-claude/prompt-caching#cache-limitations).
* Query limits and capabilities programmatically with the [Models API](https://platform.claude.com/docs/en/api/models/list).

## Resources

<CardGroup cols={3}>
  <Card title="Prompting Claude Haiku 5.5" icon="lightbulb" href="https://platform.claude.com/docs/en/build-with-claude/prompt-engineering/prompting-claude-haiku-5-5">
    Behavioral differences and prompting patterns specific to Claude Haiku 5.5.
  </Card>

  <Card title="Reduce latency" icon="lightning" href="https://platform.claude.com/docs/en/test-and-evaluate/strengthen-guardrails/reduce-latency">
    Choose a model and effort level, shape prompts, and stream output for faster responses.
  </Card>

  <Card title="Adaptive thinking" icon="brain" href="https://platform.claude.com/docs/en/build-with-claude/thinking/adaptive">
    Claude Haiku 5.5 determines when and how much to think. Steer depth with `effort`.
  </Card>

  <Card title="Context windows" icon="stack" href="https://platform.claude.com/docs/en/build-with-claude/context-windows">
    How the context window is counted and managed.
  </Card>
</CardGroup>

## Reference

<CardGroup cols={3}>
  <Card title="System prompt" icon="text" href="https://platform.claude.com/docs/en/release-notes/system-prompts/claude-haiku-5-5">
    The system prompt Claude Haiku 5.5 uses on claude.ai and the Claude apps.
  </Card>

  <Card title="System card" icon="file" href="https://www.anthropic.com/document/claude-haiku-5-5-system-card">
    Safety evaluations and deployment decisions for Claude Haiku 5.5.
  </Card>

  <Card title="Pricing" icon="coins" href="https://platform.claude.com/docs/en/about-claude/pricing">
    Full price list, including batch discounts and prompt caching rates.
  </Card>

  <Card title="Model IDs and versioning" icon="fingerprint" href="https://platform.claude.com/docs/en/about-claude/models/model-ids-and-versions">
    How model IDs, aliases, and pinned snapshots work.
  </Card>

  <Card title="Model deprecations" icon="clock" href="https://platform.claude.com/docs/en/about-claude/model-deprecations">
    Lifecycle status and retirement commitments for every Claude model.
  </Card>
</CardGroup>