---
title: Claude Haiku 5.5 migration guide
url: https://platform.claude.com/docs/en/models/haiku-5-5/migration-guide
description: Switch to Claude Haiku 5.5 from earlier Haiku models with this migration guide. The guidance to enable Claude Haiku 5.5 includes the new model ID, settings that return errors, thinking changes, and a checklist for each starting model.
---

Let Claude help you migrate your code

Migrate an existing project:

```text
/claude-api migrate this project to claude-haiku-5-5
```

Check what would break:

```text
/claude-api list what breaks moving to claude-haiku-5-5. Don’t edit code.
```

Explain it:

```text
Read https://platform.claude.com/docs/en/models/haiku-5-5/migration-guide and explain what changes moving to Claude Haiku 5.5
```

<Note>
  This guide covers migrating [Messages API](https://platform.claude.com/docs/en/build-with-claude/working-with-messages) code. If you use [Claude Managed Agents](https://platform.claude.com/docs/en/managed-agents/overview), follow the [steps for moving an agent to a new model](https://platform.claude.com/docs/en/managed-agents/migration#prepare-for-the-new-model).
</Note>

This guide covers moving code that calls Claude Haiku 4.5 to Claude Haiku 5.5. For code that calls Claude Haiku 3.5 or Claude Haiku 3, also make the changes in [Migrating to Claude Haiku 5.5 from Claude Haiku 3.5 and earlier Haiku models](https://platform.claude.com/docs/en/models/haiku-5-5/migration-guide#migrating-from-haiku-35). To move up to a Sonnet or Opus model instead, see [Migration guides](https://platform.claude.com/docs/en/about-claude/models/migration-guide). For how long Claude Haiku 4.5 stays available, see [Model deprecations](https://platform.claude.com/docs/en/about-claude/model-deprecations).

## Migration checklist by starting model

Work down the groups and stop after the one that names your current model. If you are on Claude Haiku 4.5, the first group is the whole list. Each item is one change to make in your code.

### Every starting model

1. Replace the model ID with the Claude Haiku 5.5 ID for your platform. See [Use the Claude Haiku 5.5 model ID](https://platform.claude.com/docs/en/models/haiku-5-5/migration-guide#use-the-claude-haiku-5-5-model-id).
2. Recount your prompts and revisit `max_tokens` limits and cost estimates. The same text counts as more tokens, and requests that omit `thinking` run with adaptive thinking. Large images also count as more visual tokens, which raises cost. See [Recount tokens](https://platform.claude.com/docs/en/models/haiku-5-5/migration-guide#recount-tokens) and [Configure thinking](https://platform.claude.com/docs/en/models/haiku-5-5/migration-guide#configure-thinking).
3. If your requests send `thinking: {"type": "enabled", "budget_tokens": N}`, change `thinking` to `{"type": "adaptive"}`. See [Configure thinking](https://platform.claude.com/docs/en/models/haiku-5-5/migration-guide#configure-thinking).
4. If your code reads the first content block as the answer, select blocks by `type` instead. See [Configure thinking](https://platform.claude.com/docs/en/models/haiku-5-5/migration-guide#configure-thinking).
5. Remove `temperature`, `top_p`, and `top_k` from your requests. See [Remove sampling parameters](https://platform.claude.com/docs/en/models/haiku-5-5/migration-guide#remove-sampling-parameters).
6. If your requests end `messages` with an assistant turn for the model to continue, end them with a user turn instead. See [Replace assistant prefill](https://platform.claude.com/docs/en/models/haiku-5-5/migration-guide#replace-assistant-prefill).
7. If you use computer use, replace `computer_20250124` with the `computer_toolset_20260801` toolset. On Amazon Bedrock, `computer_20251124` also works. See [Move computer use to the toolset](https://platform.claude.com/docs/en/models/haiku-5-5/migration-guide#computer-use-toolset).
8. If you replay stored conversations through a different account, replay each one through the account that produced it. See [Replay thinking blocks through the account that produced them](https://platform.claude.com/docs/en/models/haiku-5-5/migration-guide#replay-thinking-blocks-through-the-producing-account).
9. If your code changes `system`, `tools`, or earlier `messages` between requests in a conversation and sends thinking blocks back, keep the conversation append-only. See [Keep earlier turns unchanged](https://platform.claude.com/docs/en/models/haiku-5-5/migration-guide#keep-earlier-turns-unchanged).
10. If a router or fallback moves a conversation between models, keep sending its whole history. Some switches drop its reasoning. See [Check model switches](https://platform.claude.com/docs/en/models/haiku-5-5/migration-guide#check-model-switches).
11. Handle `stop_reason: "refusal"`. Claude Haiku 5.5 runs safety classifiers that can decline a request, and it has no server-side fallback. See [Safeguard refusals](https://platform.claude.com/docs/en/build-with-claude/prompt-engineering/prompting-claude-haiku-5-5#safeguard-refusals).
12. If your prompts ask the model to write its reasoning in the response, such as in `<thinking>` or `<reasoning>` tags, remove those instructions. Claude Haiku 5.5 might decline a request that includes them and return the `reasoning_extraction` category. See [Safeguard refusals](https://platform.claude.com/docs/en/build-with-claude/prompt-engineering/prompting-claude-haiku-5-5#safeguard-refusals).
13. If your code rescales point or bounding-box coordinates, use Claude Haiku 5.5’s long-edge and visual-token limits. Other limits can make the coordinates wrong with no error. See [Rescale coordinates when you cannot pre-resize](https://platform.claude.com/docs/en/build-with-claude/vision-coordinates#rescale-coordinates-when-you-cannot-pre-resize).

If your organization has a [Priority Tier](https://platform.claude.com/docs/en/api/service-tiers#supported-models) commitment on Claude Haiku 4.5, plan capacity separately: Priority Tier is not supported on Claude Haiku 5.5.

### Claude Haiku 3.5 or earlier

1. Replace the Claude Haiku 3.5 or Claude Haiku 3 model ID with the Claude Haiku 5.5 ID for your platform. See [Migrating to Claude Haiku 5.5 from Claude Haiku 3.5 and earlier Haiku models](https://platform.claude.com/docs/en/models/haiku-5-5/migration-guide#migrating-from-haiku-35).
2. If you use the `code_execution_20250522` tool, move to `code_execution_20250825` or later.
3. If you use the text editor tool, move to `text_editor_20250728`.
4. Handle the `refusal` and `model_context_window_exceeded` stop reasons.
5. If your code matches tool call string parameters exactly, allow for trailing newlines.
6. Review your prompts.

## Use the Claude Haiku 5.5 model ID

Replace the Claude Haiku 4.5 model ID with the Claude Haiku 5.5 ID for your platform.

| Platform | Claude Haiku 4.5 | Claude Haiku 5.5 |
| ----- | ----- | ----- |
| Claude API | `claude-haiku-4-5-20251001` or `claude-haiku-4-5` | `claude-haiku-5-5` |
| Amazon Bedrock (`bedrock-runtime`) | `global.anthropic.claude-haiku-4-5-20251001-v1:0` | `global.anthropic.claude-haiku-5-5` |
| Amazon Bedrock (`bedrock-mantle`) | `anthropic.claude-haiku-4-5` | `anthropic.claude-haiku-5-5` |
| Claude Platform on AWS | `claude-haiku-4-5` | `claude-haiku-5-5` |
| Claude Models on Google Cloud (Anthropic managed) | `claude-haiku-4-5-20251001` | `claude-haiku-5-5` |
| Claude Models on Google Cloud (Google managed) | `claude-haiku-4-5@20251001` | `claude-haiku-5-5` |
| Microsoft Foundry | `claude-haiku-4-5` | `claude-haiku-5-5` |

`claude-haiku-5-5` is a fixed model ID with no date suffix and no separate alias. On `bedrock-runtime`, both models also take [regional prefixes](https://platform.claude.com/docs/en/build-with-claude/claude-on-amazon-bedrock-legacy#api-model-ids) in place of `global.`. For the regions where each Amazon Bedrock endpoint serves Claude Haiku 5.5, see [AWS’s model card for Claude Haiku 5.5](https://docs.aws.amazon.com/bedrock/latest/userguide/model-card-anthropic-claude-haiku-5-5.html).

## Recount tokens

Claude Haiku 5.5 uses the same tokenizer as Claude 4.7 and later models. As with all models that use this tokenizer, the same input text produces approximately 30 percent more tokens on Claude Haiku 5.5 than on Claude Haiku 4.5. The exact increase depends on the content. Requests, responses, and streaming events keep the same shape. What changes is anything you measure or budget in tokens:

* `usage` fields and [token counting](https://platform.claude.com/docs/en/build-with-claude/token-counting) results are higher for the same text.
* A given number of tokens holds less text.
* A `max_tokens` limit tuned for Claude Haiku 4.5 might cut off equivalent output.
* Cost estimates made from Claude Haiku 4.5’s token counts need recomputing with Claude Haiku 5.5’s counts and prices, including its higher prices for long prompts. See [Pricing](https://platform.claude.com/docs/en/about-claude/pricing) and [Long context pricing](https://platform.claude.com/docs/en/about-claude/pricing#long-context-pricing).

Large images can also cost more tokens. Claude Haiku 5.5 uses the high-resolution image tier, which downscales images above 2,576 pixels on the long edge or 4,784 visual tokens. Claude Haiku 4.5 and earlier Haiku models use the standard tier, which downscales images above 1,568 pixels on the long edge or 1,568 visual tokens. An image of 2,000 by 1,500 pixels costs about 2.5 times as many visual tokens on Claude Haiku 5.5 as on Claude Haiku 4.5. See [Resolution and token cost](https://platform.claude.com/docs/en/build-with-claude/vision#evaluate-image-size).

Count your prompts with `model` set to `claude-haiku-5-5` rather than reusing counts measured on Claude Haiku 4.5.

## Configure thinking

Claude Haiku 5.5 configures thinking differently from Claude Haiku 4.5. A `thinking` value of `{"type": "enabled", "budget_tokens": N}` returns a 400 error, so a request that sends it needs a new `thinking` value.

Before, a request to Claude Haiku 4.5 set `thinking` to `enabled` with a token budget:

```json
{
  "model": "claude-haiku-4-5",
  "max_tokens": 16000,
  "thinking": { "type": "enabled", "budget_tokens": 8000 },
  "messages": [{ "role": "user", "content": "..." }]
}
```

After, the same request to Claude Haiku 5.5 uses adaptive thinking. The `thinking` value changes, and `output_config.effort` sets how much the model thinks:

```json
{
  "model": "claude-haiku-5-5",
  "max_tokens": 16000,
  "thinking": { "type": "adaptive" },
  "output_config": { "effort": "medium" },
  "messages": [{ "role": "user", "content": "..." }]
}
```

Omit the `thinking` field or send `thinking: {"type": "adaptive"}`, and use [effort](https://platform.claude.com/docs/en/build-with-claude/effort) as the control. Where Claude Haiku 4.5 ran without thinking, or with a small budget to save tokens, choose a lower effort level. At a lower level, the model thinks less, and it can skip thinking entirely on simpler requests. For prompting guidance, see [Use effort to control thinking](https://platform.claude.com/docs/en/build-with-claude/prompt-engineering/prompting-claude-haiku-5-5#use-effort-to-control-thinking).

Adaptive thinking is on unless you [turn thinking off](https://platform.claude.com/docs/en/build-with-claude/thinking/turn-off) with `thinking: {"type": "disabled"}`. Plan for these behaviors even if your requests don’t set `thinking`:

* **A response can start with thinking blocks.** Select content blocks by their `type` field rather than by position. Pass `thinking` blocks back unmodified with tool results.
* **Thinking counts toward `max_tokens`.** A request with a small limit can stop with `stop_reason: "max_tokens"` before any text. Raise the limit to leave room for thinking, or choose a lower effort level.
* **Earlier thinking adds input tokens.** Claude Haiku 5.5 [keeps thinking blocks from earlier turns](https://platform.claude.com/docs/en/build-with-claude/thinking/reference/context-and-caching#blocks-kept-by-model) in context, but Claude Haiku 4.5 keeps only the latest turn’s. To remove older blocks, use [thinking block clearing](https://platform.claude.com/docs/en/build-with-claude/context-editing#thinking-block-clearing).
* **Thinking text is empty by default.** Each block has an empty `thinking` field and only a `signature`. To receive summarized thinking, as on Claude Haiku 4.5, set `thinking: {"type": "adaptive", "display": "summarized"}`.
* **A forced tool call skips thinking.** With `tool_choice` set to `any` or a named tool, the response starts with the tool call. To let the model think first, use `tool_choice: {"type": "auto"}` and say in the prompt when to use the tool.

## Remove sampling parameters

On Claude Haiku 5.5, omit `temperature`, `top_p`, and `top_k` and use prompting to guide the model’s behavior instead.

## Replace assistant prefill

A prefill is a final assistant turn in `messages` that the model continues. Claude Haiku 4.5 accepts one when thinking is off. Claude Haiku 5.5 rejects it with a 400 error, even with thinking turned off. End `messages` with a user turn, and replace each prefill according to what it was for:

* **Output format:** use [structured outputs](https://platform.claude.com/docs/en/build-with-claude/structured-outputs), or tools with enum fields for classification.
* **Preambles:** ask in the system prompt for a direct answer.
* **Continuations:** move them to the user message, for example “Your previous response was interrupted and ended with `[previous_response]`. Continue from where you left off.”
* **Context reminders:** put them in the user turn.

## Move computer use to the toolset

Claude Haiku 4.5 supports [computer use](https://platform.claude.com/docs/en/agents-and-tools/tool-use/computer-use-tool) through the `computer_20250124` tool, with the `computer-use-2025-01-24` beta header. Claude Haiku 5.5 supports computer use through the `computer_toolset_20260801` toolset. A request to Claude Haiku 5.5 that declares `computer_20250124` returns a 400 error.

To move an integration to the toolset, drop the `computer-use-2025-01-24` beta header and replace the `tools` entry with `{"type": "computer_toolset_20260801"}`. Then, make the other request and agent-loop changes in [Migrate from `computer_20251124`](https://platform.claude.com/docs/en/agents-and-tools/tool-use/computer-use-tool#migrate-from-computer-20251124). Zoom is on by default in the toolset; if your environment doesn’t implement it, add `"configs": {"zoom": {"enabled": false}}`. If you send the `fine-grained-tool-streaming-2025-05-14` beta header, replace it with `eager_input_streaming: true` on each user-defined tool that needs fine-grained streaming. A request that sends the header with a toolset entry returns a 400 error.

On Amazon Bedrock, Claude Haiku 5.5 also accepts the `computer_20251124` tool with the `computer-use-2025-11-24` beta header.

Claude Haiku 5.5 supports the [browser use tool](https://platform.claude.com/docs/en/agents-and-tools/tool-use/browser-use-tool) (`browser_toolset_20260801`) for tasks inside webpages. Claude Haiku 4.5 doesn’t support it.

## Replay thinking blocks through the account that produced them

Thinking blocks from Claude Haiku 5.5 work only in the account that produced them or in an account linked to it. When another account sends one of these blocks, the API drops the block before the model receives it, and the request succeeds without that reasoning. This affects code that stores conversations and replays them through a different account, for example a service that serves several customers from one conversation store. Replay each conversation through the account that produced it. See [Accounts and cloud platforms](https://platform.claude.com/docs/en/build-with-claude/preserved-thinking#account-bound-thinking).

## Keep earlier turns unchanged

Keep conversations append-only. A Claude Haiku 5.5 thinking block stays valid only while everything sent before it is unchanged: the `system` prompt, the `tools`, and every earlier message.

Failing the [prefix check](https://platform.claude.com/docs/en/build-with-claude/preserved-thinking/prefix-checks#prefix-check) might or might not result in a [400 error](https://platform.claude.com/docs/en/api/errors#thinking-block-conversation-mismatch). To identify and handle both cases, see [Prefix checks on thinking blocks](https://platform.claude.com/docs/en/build-with-claude/preserved-thinking/prefix-checks).

For the changes that trigger the error and what to do instead, see [If your code changes the system prompt, tools, or history](https://platform.claude.com/docs/en/build-with-claude/preserved-thinking/prefix-checks#what-to-check).

## Check model switches

If a router or fallback moves a conversation between models, [keep sending its whole history](https://platform.claude.com/docs/en/build-with-claude/preserved-thinking#switching-models). A switch from Claude Haiku 4.5 to Claude Haiku 5.5 keeps the conversation’s reasoning. Claude Haiku 4.5 can’t read Claude Haiku 5.5’s thinking blocks, so the API drops them from requests to Claude Haiku 4.5 without an error.

For other switches, see [Which model switches keep the reasoning](https://platform.claude.com/docs/en/build-with-claude/preserved-thinking#which-model-switches-keep-reasoning).

## Migrating to Claude Haiku 5.5 from Claude Haiku 3.5 and earlier Haiku models

Claude Haiku 3.5 and Claude Haiku 3 are retired on the Claude API, Amazon Bedrock, and Claude Models on Google Cloud (Google managed). See [Model deprecations](https://platform.claude.com/docs/en/about-claude/model-deprecations).

From either model, first apply every preceding section, then these changes:

* **Model ID:** Replace `claude-3-5-haiku-20241022`, its alias `claude-3-5-haiku-latest`, or `claude-3-haiku-20240307` with `claude-haiku-5-5`. On Claude Models on Google Cloud (Google managed), replace `claude-3-5-haiku@20241022` with `claude-haiku-5-5`. On Amazon Bedrock, use the Claude Haiku 5.5 ID from [Use the Claude Haiku 5.5 model ID](https://platform.claude.com/docs/en/models/haiku-5-5/migration-guide#use-the-claude-haiku-5-5-model-id).
* **Code execution:** Claude Haiku 5.5 accepts `code_execution_20250825` and later versions. If you use the Python-only `code_execution_20250522`, move to one of them. See [Upgrade to latest tool version](https://platform.claude.com/docs/en/agents-and-tools/tool-use/code-execution-tool#upgrade-to-latest-tool-version).
* **Text editor:** If you use the text editor tool, move to `text_editor_20250728` (tool name `str_replace_based_edit_tool`), which has no `undo_edit` command. See [Text editor tool](https://platform.claude.com/docs/en/agents-and-tools/tool-use/text-editor-tool).
* **Stop reasons:** Handle `refusal` and `model_context_window_exceeded`. See [Stop reasons and fallback](https://platform.claude.com/docs/en/build-with-claude/handling-stop-reasons).
* **Trailing newlines:** Claude 4.5 and later models keep trailing newlines in tool call string parameters. If your code matches those strings exactly, allow for them.
* **Prompts:** Claude 4 and later models have a more concise, direct communication style and need explicit direction. Review your prompts against [Prompting Claude Haiku 5.5](https://platform.claude.com/docs/en/build-with-claude/prompt-engineering/prompting-claude-haiku-5-5) and [Prompting best practices](https://platform.claude.com/docs/en/build-with-claude/prompt-engineering/claude-prompting-best-practices).