---
title: What's new in Claude Haiku 5.5
url: https://platform.claude.com/docs/en/models/haiku-5-5/whats-new-haiku-5-5
description: Overview of new capabilities, breaking changes, and behavior changes in Claude Haiku 5.5, with a link to each feature's guide and to the migration guide for code changes.
---

Claude Haiku 5.5 is built for high-volume, latency-sensitive work such as classification, routing, extraction, and subagent tasks. It supports adaptive thinking with the effort parameter, a 1M token context window, and up to 128k output tokens. It uses the same newer tokenizer as Claude 4.7 and later models, so the same text counts as approximately 30 percent more tokens than on Claude Haiku 4.5. Its thinking blocks work only in the account that produced them, or in an account linked to it.

For code changes, see the [migration guide](https://platform.claude.com/docs/en/models/haiku-5-5/migration-guide). For model IDs, pricing, and limits, see the [Claude Haiku 5.5 overview](https://platform.claude.com/docs/en/models/haiku-5-5/overview). For prompting guidance, see [Prompting Claude Haiku 5.5](https://platform.claude.com/docs/en/build-with-claude/prompt-engineering/prompting-claude-haiku-5-5).

## Summary of changes from Claude Haiku 4.5

Each row names one change, whether it is new, changed, or breaking, and what your code has to do.

| Change | Type | Action needed |
| ----- | ----- | ----- |
| [Adaptive thinking and effort](https://platform.claude.com/docs/en/models/haiku-5-5/whats-new-haiku-5-5#adaptive-thinking-and-effort) | New | Optional: set `effort` to trade response quality against speed and cost. |
| [Larger context window and output](https://platform.claude.com/docs/en/models/haiku-5-5/whats-new-haiku-5-5#larger-context-window-and-output) | New | None. Existing `max_tokens` values stay valid, but thinking tokens count toward them. Long prompts are billed at higher prices; see [Long context pricing](https://platform.claude.com/docs/en/about-claude/pricing#long-context-pricing). |
| [Browser use tool](https://platform.claude.com/docs/en/agents-and-tools/tool-use/browser-use-tool) | New | None. |
| [Safety classifiers can decline a request](https://platform.claude.com/docs/en/build-with-claude/refusals-and-fallback#refusal-response) | New | Handle `stop_reason: "refusal"` in your client. Server-side fallback isn’t available. Remove prompt instructions that ask the model to write its reasoning. |
| [Manual extended thinking returns an error](https://platform.claude.com/docs/en/models/haiku-5-5/migration-guide#configure-thinking) | Breaking | Replace `budget_tokens` with adaptive thinking. |
| [Sampling parameters can return an error](https://platform.claude.com/docs/en/models/haiku-5-5/migration-guide#remove-sampling-parameters) | Breaking | Omit `temperature`, `top_p`, and `top_k`. |
| [Assistant message prefill returns an error](https://platform.claude.com/docs/en/models/haiku-5-5/migration-guide#replace-assistant-prefill) | Breaking | End `messages` with a user turn. |
| [`computer_20250124` returns an error](https://platform.claude.com/docs/en/models/haiku-5-5/migration-guide#computer-use-toolset) | Breaking | Replace it with `computer_toolset_20260801`. On Amazon Bedrock, `computer_20251124` also works. |
| [Changing earlier turns invalidates thinking blocks](https://platform.claude.com/docs/en/models/haiku-5-5/migration-guide#keep-earlier-turns-unchanged) | Breaking | Keep conversations append-only if you send thinking blocks back. |
| [Responses can start with thinking blocks](https://platform.claude.com/docs/en/models/haiku-5-5/whats-new-haiku-5-5#responses-can-begin-with-thinking-blocks) | Changed | Select content blocks by `type`, not by position. |
| [Thinking text is omitted by default](https://platform.claude.com/docs/en/models/haiku-5-5/migration-guide#configure-thinking) | Changed | To receive summarized thinking, set `thinking.display` to `"summarized"`. |
| [Same text counts as more tokens](https://platform.claude.com/docs/en/models/haiku-5-5/whats-new-haiku-5-5#same-text-counts-as-more-tokens) | Changed | Recount prompts and revisit `max_tokens` and cost estimates. |
| [Replaying thinking blocks across accounts](https://platform.claude.com/docs/en/models/haiku-5-5/whats-new-haiku-5-5#replaying-thinking-blocks-across-accounts) | Changed | If you replay stored conversations through a different account, replay each through the account that produced it. |
| [Earlier thinking blocks stay in context](https://platform.claude.com/docs/en/models/haiku-5-5/whats-new-haiku-5-5#earlier-thinking-blocks-stay-in-context) | Changed | Expect more input tokens in multi-turn conversations. To remove older blocks, use [thinking block clearing](https://platform.claude.com/docs/en/build-with-claude/context-editing#thinking-block-clearing). |
| [Shorter prompts can be cached](https://platform.claude.com/docs/en/build-with-claude/prompt-caching#cache-limitations) | Changed | None. The minimum cacheable prompt length is 512 tokens, down from 4,096 on Claude Haiku 4.5, so a prompt in between that sets `cache_control` is cached on Claude Haiku 5.5. |
| [Context awareness tags aren’t injected](https://platform.claude.com/docs/en/build-with-claude/context-windows#context-awareness) | Changed | To give the model an explicit budget for an agentic loop, use [task budgets](https://platform.claude.com/docs/en/build-with-claude/task-budgets) (beta). |

## New capabilities

### Adaptive thinking and effort

With [adaptive thinking](https://platform.claude.com/docs/en/build-with-claude/thinking), Claude Haiku 5.5 determines when and how much to think. Adaptive thinking is on by default. Although you can still turn thinking off with `thinking: {"type": "disabled"}` at `high` effort or below, the better way to trade response quality against speed and cost is to use the [effort parameter](https://platform.claude.com/docs/en/build-with-claude/effort).

### Larger context window and output

Claude Haiku 5.5 has a 1M token [context window](https://platform.claude.com/docs/en/build-with-claude/context-windows) and returns up to 128k output tokens, up from 200k and 64k on Claude Haiku 4.5. Existing `max_tokens` values stay valid, but thinking tokens count toward `max_tokens`, so a small limit can stop after a `thinking` block and before any text. See [Configure thinking](https://platform.claude.com/docs/en/models/haiku-5-5/migration-guide#configure-thinking). Long prompts are billed at higher prices; see [Long context pricing](https://platform.claude.com/docs/en/about-claude/pricing#long-context-pricing).

## Behavior changes

### Responses can start with thinking blocks

Adaptive thinking is on by default, so a response can start with one or more `thinking` blocks even when the request doesn’t mention thinking. Code that reads the first content block as the answer needs to select blocks by their `type` field. See [Configure thinking](https://platform.claude.com/docs/en/models/haiku-5-5/migration-guide#configure-thinking) in the migration guide.

### Earlier thinking blocks stay in context

Claude Haiku 5.5 keeps thinking blocks from all earlier assistant turns in context, and they count as input tokens. Claude Haiku 4.5 kept only the latest turn’s blocks. Multi-turn conversations therefore carry more input tokens than the tokenizer change alone explains. To remove older blocks, use [thinking block clearing](https://platform.claude.com/docs/en/build-with-claude/context-editing#thinking-block-clearing). See [Blocks kept by model](https://platform.claude.com/docs/en/build-with-claude/thinking/reference/context-and-caching#blocks-kept-by-model).

### Same text counts as more tokens

Claude Haiku 5.5 uses the same newer tokenizer as Claude 4.7 and later models. As with all models that use this tokenizer, the same input text produces approximately 30 percent more tokens on Claude Haiku 5.5 than on Claude Haiku 4.5. The exact increase depends on the content. The shape of requests and responses doesn’t depend on the tokenizer, but anything you measure or budget in tokens changes. See [Recount tokens](https://platform.claude.com/docs/en/models/haiku-5-5/migration-guide#recount-tokens) in the migration guide.

### Replaying thinking blocks across accounts

Thinking blocks from Claude Haiku 5.5 work only in the account that produced them, or in an account linked to it. This matters only if you store conversations and replay them through a different account. See [Replay thinking blocks through the account that produced them](https://platform.claude.com/docs/en/models/haiku-5-5/migration-guide#replay-thinking-blocks-through-the-producing-account).
